5 min read

Impact trends: What agents may change in 2026

5 min read
8 min remaining

Trend 6: Productivity gains reshape software development economics

Organizations that intelligently integrate agents into their software development lifecycle will see timeline compression that affects what projects are viable and how quickly companies can respond to market opportunities.

Predictions

  • Three multipliers drive acceleration: Agent capabilities, orchestration improvements, and better use of human experience compound to create step-function improvements rather than linear gains as each enables the others.
  • Timeline compression changes project viability: Development that once took weeks now takes days, making previously unviable projects feasible and enabling organizations to respond to market opportunities more quickly.
  • Economics of software development shift: Total cost of ownership decreases as agents augment engineer capacity, project timelines shorten, and faster time to value improves return on investment.

Productivity through output volume, not just speed

Internal research at Anthropic reveals an interesting productivity pattern: engineers report a net decrease in time spent per task category, but a much larger net increase in output volume. This suggests that AI enables increased productivity primarily through greater output—more features shipped, more bugs fixed, more experiments run—rather than simply doing the same work faster.

Notably, about 27% of AI-assisted work consists of tasks that wouldn't have been done otherwise: scaling projects, building nice-to-have tools like interactive dashboards, and exploratory work that wouldn't be cost-effective if done manually. Engineers report fixing more "papercuts"—minor issues that improve quality of life but are typically deprioritized—because AI makes addressing them feasible.

Trend 7: Non-technical use cases expand across organizations

We anticipate that one of the most significant trends in 2026 will be steady growth in agentic coding used by functional and business-process teams to create their own solutions to problems they experience, and improvements to processes they use every day.

Predictions

  • Coding capabilities democratize beyond engineering: Non-technical teams across sales, marketing, legal, and operations gain the ability to automate workflows and build tools with little or no engineering intervention or coding expertise.
  • Domain experts implement solutions directly: The hands-on experts who understand problems deeply gain confidence in using agents to initiate solutions themselves, removing the bottleneck of filing a ticket and then waiting for development teams.
  • Productivity gains extend across entire organizations: Problems not worth engineering time get solved, experimental workflows become trivial to attempt, and manual processes get automated.

Trend 8: Agentic coding improves security defenses—but also offensive uses

Agentic coding is transforming security in two directions at once. As models become more powerful and better aligned, building security into products becomes easier. Now, any engineer can leverage AI to perform security reviews, hardening, and monitoring that previously required specialized expertise. But the same capabilities that help defenders are also capable of helping attackers scale their efforts.

Predictions

  • Security knowledge becomes democratized: With improved agents, any engineer can become a security engineer capable of delivering in-depth security reviews, hardening, and monitoring. Engineers will still need to consider security and consult with specialists, but it will become easier to build hardened and secure applications.
  • Threat actors scale attacks: While agents will benefit defensive uses, they will also benefit offensive uses. In order to defend against this dual-use technology, it will become more important for engineers to build in security from the start.
  • Agentic cyber defense systems rise: Automated agentic systems enable security responses at machine speed, automating detection and response to match the pace of autonomous threats.

The balance favors prepared organizations. Teams that use agentic tools to bake security in from the start will be better positioned to defend against adversaries using the same technology.